# 1. Introduction

Purpose: Frame the notebook around the problem being solved and the value delivered, not the machinery being built.

### Structure

Hook with the problem (1-2 sentences)
Why it matters (1-2 sentences)
What you'll be able to do (2-4 bullet points as learning objectives)
Optional: What this unlocks (1 sentence on broader applications)
You can lead with a problem, or a value, but not with the machinery. List Terminal Learning Objectives (TLOs) and Enabling Learning Objectives (ELOs) upfront, then map them back in the conclusion. This creates a learning contract with the user.

Good: 
Your engineering team's GitHub Actions workflows fail for dozens of reasons: flaky tests, dependency conflicts, infrastructure issues, or real bugs. 

Manually triaging which failures need immediate attention versus which can wait wastes hours of senior engineer time every week. 

An AI observability agent can monitor your CI/CD pipelines 24/7, distinguish signal from noise, and escalate only what matters—cutting manual triage time by 60-80% while ensuring critical failures never slip through. 

Bad:
In this notebook we will build a research agent. Research agents are useful because they can search the internet and analyze information. We will use the Claude Code SDK to create an agent with the WebSearch tool.

You will learn how to:
- Use the `query()` function
- Set up a `ClaudeSDKClient`
- Enable the WebSearch tool
- Handle multi-turn conversations

### Template

```
## Introduction

[2-3 sentences: What's the problem? Why is it hard/important?]

[1-2 sentences: Why solving this problem matters / what value it unlocks]

**By the end of this cookbook, you'll be able to:**
- [Action verb] [specific capability] [context/constraint]
- [Action verb] [specific capability] [context/constraint]
- [Action verb] [specific capability] [context/constraint]
- [Optional 4th point for advanced outcome]

[1-2 sentences: How this pattern extends to other use cases]
```

# 2. Prerequisites & Setup
Setup the general requirements for this project that a user would need in order to be successful. These are both software requirements (e.g. python >= 3.11, anthropic>=0.71) and non-software (working knowledge of Python, familiarity with RAG architecture). 

When installing use pip, use %%capture to avoid printing pip install to the jupyter stdout (this can be very noisy).

```markdown
## Prerequisites

Before following this guide, ensure you have the following:

* [Must-have knowledge/tools - without these, the cookbook won't work]


## Setup

[Step-by-step instructions with explanations]
[Prefer `dotenv` over `os.setenv`]
```

Good:
```markdown
%%capture
%pip install -U anthropic scikit-learn voyageai

--- 

import anthropic
import dotenv

# Teaches good habits
dotenv.load_dotenv()

# constant model name is easier to change 
MODEL = "claude-haiku-4-5"

client = anthropic.Anthropic()
```

Bad:

```markdown
%pip install anthropic
%pip install foo
%pip install bar
%pip install baz
%pip install this
%pip install that

--

# Teaches bad habits
os.environ["ANTHROPIC_API_KEY"] = "YOUR_ANTHROPIC_API_KEY"

# redundant
client = Anthropic(api_key=os.getenv('ANTHROPIC_API_KEY')
```

### Template

```markdown
## Prerequisites

Before following this guide, ensure you have:

**Required Knowledge:**
- Python fundamentals - comfortable with functions, loops, and basic data structures
- Basic understanding of APIs and JSON

**Required Tools:**
- Python 3.11 or higher
- Anthropic API key ([get one here](https://platform.claude.com))

**Recommended:**
- Familiarity with async/await patterns in Python
- Basic knowledge of RAG architecture concepts

## Setup

First, install the required dependencies:

~~~python
%%capture
%pip install -U anthropic scikit-learn numpy python-dotenv
~~~


**Note:** Ensure your `.env` file contains:
ANTHROPIC_API_KEY=your_key_here


Load your environment variables and configure the client:

~~~python
import anthropic
from dotenv import load_dotenv

load_dotenv()

MODEL = "claude-sonnet-5-5"

client = anthropic.Anthropic()
~~~
```


# 3. Core Cookbook Sections
Each feature/concept gets its own section that teaches through demonstration, not documentation.

You may wish to include an architecture overview, show an entire project, or build toward a larger one. Feel free to include visuals to help break up long content. Prefer inline images over linking to external content. 

Avoid feature dumps, over-explaining the obvious, and code without context. 

Code blocks should explain what they're about to do before they are introduced, and what we just learned after they are run.

4. Conclusion
Conclusions should map back to the learning objects and direct readers to other readings, links, or ideas to pursue. 

Good:
```
## Recap of what we did in this guide

In this guide, we explored how to build MCP tools that can be called programatically via the SDK, enabling scalable and fault-tolerant workflows. We covered:

* Setting up the MCP Server
* An unoptimized example
* A better example
* Considerations for production use cases 

You can further apply these lessons in real projects. Consider the following:

1. Add additional observability through X and Y
2. Consider the performance characteristics of this problem at scale

And so on..
```
Bad:


This has less emphasis on how to apply what the reader has learned to their specific context.
```
We've demonstrated how the Claude Code SDK enables you to build sophisticated multi-agent systems
```

